# Events
Source: https://modelcontextprotocol.io/extensions/events/overview

Subscribe to events in upstream systems and react when they happen

The [ext-events repository](https://github.com/modelcontextprotocol/ext-events)
contains the full specification for the official Events extension
(`io.modelcontextprotocol/events`). [SEP-3415](/seps/3415-events-extension) is
Final, and the extension is in Beta. The
[Tasks and Events Working Group](/community/working-groups/tasks-events)
maintains it.

> [card] [modelcontextprotocol/ext-events](https://github.com/modelcontextprotocol/ext-events)
>
> Full specification and documentation for MCP Events.

MCP is request-driven: a user or a model asks, and a server answers. Agents
increasingly need to act on things that happen when nobody is asking, such as a
new email, a push to a repository or a production incident. MCP Events lets a
client subscribe to these upstream events, with arguments, and have an agent
react when they occur, even when no user is present.

## Why not existing notifications?

MCP already has notifications such as `notifications/resources/updated` and the
`list_changed` family. They don't cover this use case:

* **No parameters or payload.** A notification says that a URI or a list
  changed. It can't express "a P1 incident was created for service X", because
  there are no subscription arguments, no payload schema and no payload.
* **A live connection is required.** Notifications arrive only on an open
  `subscriptions/listen` stream. A client that isn't connected receives nothing.
* **No resumption.** There is no cursor, so anything that happens during a
  disconnect is lost, and the client can't tell that it missed anything.

The deployments that need events also differ. A serverless server can't hold a
connection per subscriber, a client behind NAT can't receive a callback, and a
cost-sensitive client shouldn't poll. That's why Events defines three delivery
modes, and a server picks the ones that fit each event type.

## How Events work

1. **Capability negotiation.** The server advertises
   `io.modelcontextprotocol/events` in its `server/discover` capabilities. The
   client may declare the same identifier in its per-request capabilities.

2. **Discovery.** The client calls `events/list`. Each event type has a `name`,
   an `inputSchema` for subscription arguments, a `payloadSchema` for the data
   it delivers, and the `delivery` modes it supports.

3. **Subscription.** The client subscribes with an event name and arguments,
   using one of the modes the event type lists. A `null` cursor means "start
   from now".

4. **Delivery.** Each event arrives as an occurrence:
   `{eventId, name, timestamp, data, cursor}`. The client stores the cursor
   after each delivery.

5. **Resumption.** After a disconnect or a restart, the client resubscribes
   with its stored cursor. If the server can't serve from that position, it
   says so with `truncated: true`, so the client knows that events were skipped.

6. **Reaction.** The client SDK hands each event to the agent runtime, which
   decides how to react, for example by starting a new agent turn.

```mermaid theme={null}
sequenceDiagram
    participant Client
    participant Server

    Client->>Server: events/list
    Server-->>Client: event types (name, inputSchema, payloadSchema, delivery)

    Client->>Server: events/poll {name, arguments, cursor: null}
    Server-->>Client: {events: [], cursor, nextPollMs}

    Note over Client: Wait nextPollMs

    Client->>Server: events/poll {name, arguments, cursor}
    Server-->>Client: {events: [occurrence], cursor, nextPollMs}

    Note over Client: Hand the event to the agent runtime
```

## Delivery modes

None of the three modes is mandatory. An event type lists any non-empty subset
of them, and the client SDK picks one it can use.

| Mode | Method | How it works | Good fit for |
| - | - | - | - |
| **Poll** | `events/poll` | The client asks for new events at the interval the server recommends. The server holds no per-client state. | Stateless and serverless servers, simple clients |
| **Push** | `events/stream` | The client holds a long-lived request open, and the server delivers events on it as notifications. | Local (stdio) servers, clients that stay connected |
| **Webhook** | `events/subscribe` | The client registers an `https` callback URL, and the server POSTs signed events to it under a renewable TTL. | Remote servers, clients that can't hold a connection |

SDKs typically prefer webhook when the client has a callback endpoint, then
push, then poll. A client can override the choice per subscription.

## When to use Events

Events are a good fit when your use case involves:

**Reacting to upstream activity.** New messages, repository pushes, payments,
incidents or calendar changes that an agent should act on.

**Unattended agents.** Background agents that run when no user is present and
need to be woken by something happening.

**Filtered streams.** Subscriptions that narrow a large stream with arguments,
such as "P1 incidents for service X" or "email from this sender".

If the client is waiting for the result of a long-running operation it started
itself, use [Tasks](/extensions/tasks/overview) instead.

## Cursors and delivery guarantees

Cursors are opaque, server-defined positions in the event stream. They make
delivery at-least-once when the upstream is durable and the client resumes from
its last cursor.

* **Replay is optional per event type.** A server returns `cursor: null` for an
  event type that has no addressable history. The client then always starts
  from now, and accepts that events during a gap can't be recovered.
* **Bounded replay.** A client can pass `maxAgeMs` with a stale cursor, so that
  a host that was offline for a week gets at most, say, the last five minutes.
* **Deduplication.** `eventId` is stable for an upstream event, so a client can
  discard duplicates within a subscription.
* **Ordering.** Poll and push deliver events in order within a subscription.
  Webhook ordering is best-effort, and the `timestamp` field orders events.

The client owns its list of subscriptions. There is no server method that lists
them, and the client can rebuild server-side state at any time.

## Security model

* **Payloads are untrusted data.** Event payloads come from external systems
  and can carry prompt injection. Treat them like tool results, and sanitize or
  sandbox them before they reach a model.
* **Minimal payloads.** Servers should send enough to identify and triage an
  event, such as a sender, subject and ID, and let the client fetch full content
  with tools.
* **Authorization at every step.** The server checks permission at subscribe
  time, re-checks at delivery time, and terminates the subscription if access is
  revoked. Receiving an event never authorizes the agent to act: its follow-up
  tool calls go through normal MCP authorization.
* **Webhook hardening.** Deliveries are signed with
  [Standard Webhooks](https://www.standardwebhooks.com/) HMAC signatures.
  Callback URLs must be `https`, the server verifies an endpoint before it
  delivers to it, and it validates destination IPs to prevent SSRF.

## Implementation guide

### For MCP clients

**1. Declare support**

Include the extension in the per-request capabilities you send:

```jsonc theme={null}
{
  "params": {
    // Other fields...
    "_meta": {
      "io.modelcontextprotocol/clientCapabilities": {
        "extensions": {
          "io.modelcontextprotocol/events": {},
        },
      },
    },
  },
}
```

Don't send `events/*` requests to a server that hasn't advertised the extension.

**2. Discover and subscribe**

Call `events/list`, validate subscription arguments against each event type's
`inputSchema`, and pick a delivery mode from its `delivery` list.

**3. Persist cursors**

Store the latest cursor for each subscription durably, and resume from it after
a restart. Treat `truncated: true` as a possible gap, and re-read authoritative
state with tools if it matters.

**4. Deliver events safely**

Deduplicate by `eventId`, and treat payloads as untrusted before passing them
to a model.

### For MCP servers

**1. Advertise support**

Include the extension in your `server/discover` capabilities. Set `listChanged`
if you send `notifications/events/list_changed`:

```jsonc theme={null}
{
  "result": {
    // Other fields...
    "capabilities": {
      "extensions": {
        "io.modelcontextprotocol/events": {
          "listChanged": true,
        },
      },
    },
  },
}
```

**2. Describe event types**

Return each event type from `events/list` with its `inputSchema`,
`payloadSchema` and supported `delivery` modes. Evolve schemas additively, and
publish a breaking change under a new event name.

**3. Use upstream identifiers**

Use the upstream system's stable event ID as `eventId`, and encode the upstream
position in the cursor, so that clients can resume and deduplicate.

**4. Check authorization**

Verify that the principal may subscribe with the given arguments, and terminate
subscriptions when access is revoked.

## Client support

> [!NOTE]
>
> MCP Events is an extension to the [core MCP specification](/specification/latest).
> It requires protocol revision `2026-07-28` or later.

See the [client matrix](/extensions/client-matrix) for extension support across
clients. Events requires explicit opt-in from both client and server.

## Specification

The Events extension is specified in the
[ext-events repository](https://github.com/modelcontextprotocol/ext-events). It
uses the standard MCP [extension negotiation](/extensions/overview#negotiation)
mechanism. For the design rationale, see
[SEP-3415](/seps/3415-events-extension).